# Third-party notices

## Common Weakness Enumeration (CWE™)

This plugin maps CWE identifiers to entries of the CWE-1003 "Weaknesses for Simplified Mapping of Published Vulnerabilities" view and carries those entries' titles. That data is derived from the Common Weakness Enumeration catalog, Version 4.20, published by The MITRE Corporation at https://cwe.mitre.org/, and is used under the CWE Terms of Use (https://cwe.mitre.org/about/termsofuse.html), reproduced here as they require:

> CWE™ is free to use by any organization or individual for any research, development, and/or commercial purposes, per these CWE Terms of Use. Accordingly, The MITRE Corporation hereby grants you a non-exclusive, royalty-free license to use CWE for research, development, and commercial purposes. Any copy you make for such purposes is authorized on the condition that you reproduce MITRE's copyright designation and this license in any such copy.

Copyright © 2006–2026, The MITRE Corporation. CWE is a trademark of The MITRE Corporation.
