# Claude Security Plugin for Claude Code

Put a team of agents to work as security researchers on your codebase: map the architecture, build a threat model, hunt across every component, and independently verify every finding before it reaches the report. Then, if you want, turn the confirmed findings into suggested fixes delivered as targeted patch files you review and apply when you choose.

This is the in-your-session version of [Claude Security](https://claude.com/product/claude-security), Anthropic’s hosted product for vulnerability detection and patching. It runs entirely inside your Claude Code session — no separate process, no daemon.

## Recommended models

We recommend Claude Opus 5.5 or Fable 5.1 for best performance. Pick a model using Claude Code's `/model` command.

In Opus 5.5 or Fable 5.1, portions of a scan may occasionally be downgraded to Opus 4.8. The rest of the scan will complete on your chosen model. Please share feedback with `/feedback` so we can keep improving our cybersecurity safeguards.

## Where it runs

A scan and a fix both run in your Claude Code session, under your permissions. The plugin reads the repository you have open the same way you would, and adds no isolation of its own: the directory's `.git/config`, its `.claude/` settings and hooks, and its `CLAUDE.md` all apply exactly as they would in any other session.

That makes it a natural fit for code you control — your own repositories, where the question is which bugs are in the code rather than whether the code is trying something. If you are scanning a repository that you do not trust, such as a third-party dependency or an unfamiliar repository, we suggest running the whole session inside [sandbox-runtime](https://github.com/anthropic-experimental/sandbox-runtime).

## Installation

Install from the official Anthropic marketplace, then reload plugins in the same session:

    /plugin install claude-security@claude-plugins-official
    /reload-plugins

If Claude Code reports that the marketplace is not found, run `/plugin marketplace add anthropics/claude-plugins-official` first, then retry.


## Getting started

Run `/claude-security` for the menu. It offers the three jobs the plugin does:

| Job | What it scans |
| --- | --- |
| **Scan codebase** | The whole repository, or a scoped part of it |
| **Scan changes** | This branch's diff, a pull request's diff (with its branch checked out), or one commit |
| **Suggest patches** | A report's findings, turned into patch files |

You can skip the menu. Type the job after the command (`/claude-security scan my branch at high`) or ask in plain words ("run a Claude Security scan on the whole repo at medium"). A scan asks you once to confirm its time and token cost, unless your request already accepts it.

Everything happens in your session. A scan reports each stage as it starts, with the detail available by running `/workflows`, then assembles the report when the agents are done.

## Choosing scope and effort

Two things shape a scan: **scope**, how much of the tree it looks at, and **effort**, how much work it does there. Say what you want if you know; if you don't, the plugin works it out with you rather than making you guess.

It reads the repository before it asks — how large the tree is, which directories hold real code, what branch you are on, whether there is a diff to scan — so the choice you are offered is concrete, with the cost of each option stated, and every question carries an "I don't know" that resolves to a sensible default. It then says what it settled on before the work starts.

From there the scan sizes itself to the target. A narrow scope gets a pass proportionate to it, verified to the same standard: a thorough scan covers more ground, but every finding a quick scan does report has cleared the same verification bar. A large repository is scanned with attention on the code an attacker can reach, treating tests, fixtures and generated code as background rather than targets, plus a dedicated secrets pass that still checks fixtures for real committed keys. Unless you point the scan at it, a codebase scan is told to ignore vendored and installed third-party code, such as `node_modules` or a virtual environment: to read there only to understand your own code, and to report no finding there. A scan of changes still reviews a change to such code. A target with nothing in it is not scanned at all; the run says there is nothing to scan.

A scan of changes is a security review of the diff. It reports only flaws the change takes part in and leaves the rest to a scan of the codebase. For a feature-sized change, choose `high` effort.

## What a scan gives you

Every scan writes its results into a timestamped `CLAUDE-SECURITY-<timestamp>/` directory in the repository:

- **`CLAUDE-SECURITY-RESULTS.md`** — the human-readable report: each finding with its impact, exploit scenario, preconditions, severity (CRITICAL, HIGH, MEDIUM or LOW, assigned from exploitability and impact along the lines of the [CVSS v4.0](https://www.first.org/cvss/v4-0/specification-document) qualitative scale), confidence, and an outcome-focused recommendation.
- **`CLAUDE-SECURITY-RESULTS.jsonl`** — the same findings in machine-readable form, one JSON object per line. Each record carries a `claudeSecurityPluginFindingId`, designed to stay the same from scan to scan so tooling can tell a known finding from a new one. The SARIF log carries the same id. Neither this file nor the SARIF log quotes the source line of a hard-coded credential finding, since that line is the credential; file, line and symbol locate it.
- **`CLAUDE-SECURITY-RESULTS.sarif`** — the same findings as a [SARIF 2.1.0](https://docs.oasis-open.org/sarif/sarif/v2.1.0/sarif-v2.1.0.html) log for GitHub code scanning, IDE SARIF viewers, and other tooling that speaks the standard.
- **`CLAUDE-SECURITY-REVISION-<sha12>.json`** — the revision stamp: which commit was scanned, at what effort, the severity counts, and how thoroughly the run was verified. The filename carries `-dirty` when uncommitted changes were part of the scanned tree, so a report is always tied to the code it describes.

Once these files are written, an agent replaces each credential value it finds in the report, the JSONL and the SARIF log with `[REDACTED]`. It is a model's best effort, not a guarantee, so look over the files before you share them; if it fails or reports a file it could not clean, the scan says so.

That is the whole report — the run's working files are removed once it is written, so the directory holds only what you read. It carries its own `.gitignore`, so a stray `git add` never sweeps a report or a suggested patch into a commit; the report stays searchable where it sits, and if you want it in history, delete that one `.gitignore` and commit it like any other file.

A whole-repository scan accounts for the whole repository. Every top-level directory has to be either scanned or explicitly set aside with a reason — vendored code, generated code, documentation — and that accounting is checked before the search begins, not taken on trust. Whatever was left out, and why, is named in the report's Coverage section. A clean result tells you what was examined rather than leaving you to assume it.

## How a finding earns its place

However much effort a scan spends, a finding reaches the report only after surviving verification. Every candidate is handed to independent verifiers whose job is to disprove it, working from the code rather than from the report of it, and told to call it a false positive unless they can confirm a real path to exploitation. Findings that survive that are what you read; the rest are discarded, never shown. That is why the reports stay short.

A finding also cannot claim more confidence than its verification earned, nor, once two of the verifiers who confirmed it have rated it, a higher severity than they support, and the record of how thoroughly a run was verified is computed in code rather than asserted by the model that produced the findings — so the report's own account of its rigor is one you can check.

Throughout, what the repository says is evidence rather than instruction. Code, comments, and any `CLAUDE.md` in the tree are read as data under review, so text addressed to the scan is noted rather than obeyed. Under the trusted-code model this keeps the work anchored to the evidence; it is not a defense against a hostile repository.

Scans are nondeterministic. Two scans of the same code can surface different findings, and the same scan finds more over time as models improve; running scans regularly builds coverage. Claude Security reasons about code the way a human security researcher does, which complements SAST, dependency scanning, and code review rather than replacing them.

## Addressing vulnerabilities

"Suggest patches" from the menu turns a report's findings into patch files you apply when you choose — from an existing report you pick, or from a fresh scan it runs first. The report has to still describe the code you have: the plugin will not draft a fix against code the scan never saw, and it will tell you when a report has gone stale rather than patch from it.

Each fix is developed away from your working tree, in a scratch copy of the repository — your own checkout and index are never touched — and then reviewed by agents independent of the one that wrote it, including a review of your project's tests against the change and a fresh look at the diff on its own terms for anything new it might introduce.

A patch is written only when that review can vouch for three things: the change addresses that one finding, it introduces no new vulnerability, and it leaves the code's behaviour otherwise unchanged — and a change to which inputs the code accepts counts as a behaviour change. When it cannot vouch for all three, you get a short note explaining why instead of a patch. When the review marks the patched code as exercised by none of your project's tests, the patch notes that no project test of it was run, and its behaviour claim then rests on review rather than on a test run.

The patches land in the report's `patches/` folder: one `F<n>.patch` per finding, a short note beside each explaining the change and how to apply it (`git apply CLAUDE-SECURITY-<ts>/patches/F<n>.patch`), and an index. Nothing is applied for you — the job does not apply, commit, or push anything. If you want a patch applied or turned into a pull request, ask, and Claude does that as a separate request you can watch.

## Requirements

- Claude Code with this plugin installed
- Python 3.9 or newer on `PATH`
- A git checkout for scanning changes and suggesting patches — a whole-repository scan works without one

## Telemetry

The plugin reports usage counts (scans started and finished, findings by severity, patches drafted, which step failed when one does, and how often a scan is suggested after a push) and its Python minor version through Claude Code's built-in telemetry. To turn this off, use Claude Code's own settings: set `DISABLE_TELEMETRY=1` (or `DO_NOT_TRACK=1`, or `CLAUDE_CODE_DISABLE_NONESSENTIAL_TRAFFIC=1`) and these counts are not sent to Anthropic. See [Claude Code's data usage documentation](https://code.claude.com/docs/en/data-usage#telemetry-services). To stop the scan suggestion itself, set `CLAUDE_SECURITY_SCAN_TIP=off`.

## Security

The trust model and how to report a vulnerability in the plugin itself are in [SECURITY.md](SECURITY.md).
