# Run a scan in a full-screen view

With `--tui`, the `claude-security` command starts a scan of your repository with the Claude Security plugin, and shows its progress full screen. When the scan ends, you read the findings in the same view.

## What you need

- The `claude-security` command, on Linux or Windows, as [README.md](README.md#scan-from-your-shell) describes. It does not run on macOS, and WSL 2 is not supported.
- Node.js 18 or newer on your `PATH`. Use version 22.13 or newer if you can: its permission model is more complete.
- A window of at least 30 columns and 8 rows. At 94 columns or more, the map and the panels show side by side.

## Start

**Warning:** On Windows, the scan has no sandbox. Its agents run commands with your access. Read the [trust model](SECURITY.md#trust-model) first.

1. Open a terminal in the repository.
2. Run `claude-security --tui --provider <provider>`, with `anthropic`, `bedrock`, `vertex` or `foundry`. On Ubuntu 24.04 and newer, add `--sudo`. On Windows, use `--no-sandbox` in place of `--provider`.
3. Type `y` to accept the time and the token cost. Type `n` to cancel.

To scan only this branch's changes, add `--changes`.

## What you see

A possible flaw moves through three steps:

1. **Lead:** a researcher agent reports a place in the code.
2. **Candidate:** two or three verifier agents vote on it in the Panel stage.
3. **Finding:** the verifiers confirm it, and the report lists it. Findings show when the scan ends.

| Part | What it shows |
| --- | --- |
| Top | The repository, the branch, the sandbox state and the time since the start |
| Stages | Setup, Inventory, Sweep, Research, Panel and Report. The view highlights the stage that runs. |
| Map | Your code as dots. Each file is a tile, and a longer file has a larger tile. In a very large repository, a tile is a folder. |
| Panels | Agents, components, verifier votes, the scan target and the narration. At the end, the findings show first. |
| Counts | Files and lines read, agents, tokens, leads and candidates, as many as fit |
| Bottom | The status, the last line of the narration and the keys that work now |

| Mark on the map | Meaning |
| --- | --- |
| Faint dots | Code that no agent has read |
| Orange dots | Lines that an agent reads now |
| Strong dots | Lines that an agent has read |
| Blue dots | Files that an agent searches now |
| `✻` | An agent |
| `◆` | A lead |
| A ring or a label with an ID | A candidate |
| A colored label | With a `C` number, orange is a confirmed candidate. With an `F` number, it is a finding: red is critical, orange is high, yellow is medium, blue is low. |

## Keys

| Key | Action |
| --- | --- |
| `↑` `↓` or `k` `j` | Choose a finding, or scroll |
| `Page Up`, `Page Down` | Move up or down one page. `Space` moves down. |
| `Home`, `End` | Go to the first or the last row |
| `Enter` | Read the chosen finding, after the scan ends |
| `Tab`, `Shift+Tab` | Show the next or the previous panel (`Shift+Tab`: Linux only) |
| `l` | Show the narration: a log of what the scan does |
| `m` | Show only the map |
| `?` | Show the keys and the map legend |
| `Esc` | Close the finding, the log, the map or the help. Press it again to see the first panel. |
| `Ctrl+L` | Draw the screen again |
| `Ctrl+Z` | Go to the shell (Linux only). The scan can pause until you type `fg`. |
| `q`, `Ctrl+C` | Quit |

## Quit

**Warning:** You cannot continue a stopped scan, and it usually has no report. If you press `Ctrl+C` two times, the scan stops.

- **While the scan runs:** press `q`. The view asks you to confirm. Press `y` to stop the scan, or `n` to continue.
- **After the scan ends:** press `q` to close the view.

The command then prints a summary and the paths of the report files.

- **Exit code 0:** the scan is complete, or it had nothing to scan. Findings do not change this code.
- **Exit code 1:** the scan is not complete.
- **Exit code 2:** no scan started.

## Options

The view uses dark colors. If your terminal has a light background, add `--light`.

| Option or variable | Effect |
| --- | --- |
| `--light`, `--dark` | Uses light or dark colors. With neither, the view is light only if `COLORFGBG` names a light background. |
| `--nerd-fonts` | Shows icons. Your terminal must use a Nerd Font. |
| `CLAUDE_SECURITY_REDUCED_MOTION=1` | Shows less motion |
| `NO_COLOR=1` | Shows no color |
| `FORCE_COLOR=1`, `2` or `3` | Uses 16 colors, 256 colors or full color |
| `LC_ALL=C` | Uses only ASCII characters |

With 16 colors or no color, the view uses the colors of your terminal, and `--light` and `--dark` do nothing.

## If something looks wrong

| Sign | Cause | What to do |
| --- | --- | --- |
| "The full-screen view is off", then lines of text | Node.js is missing or too old, the plugin's path has a `*`, or the view stopped on an error | The scan continues, and one `Ctrl+C` now stops it. Before the next scan, check `node --version` and the plugin's path. |
| Lines of text, with no message | Output is a pipe or a file, input is one (with `--yes`), or `TERM` is `dumb` or, on Linux, not set | Use no pipe and no redirect. On Linux, run `export TERM=xterm-256color`. |
| A dark view in a light terminal | Dark is the default | Add `--light`. |
| No map | The window is small, or the link is slow ("slow link: less motion") | Press `m`. |
| Boxes or question marks in place of icons | The font has no such icons | Remove `--nerd-fonts`, or set `LC_ALL=C`. |
| A finding's title is "Not shown: the report can still hold credential values" | The step that removes credentials did not complete | Do not share the report files. Remove each password, key and token first. |
| Other text shows on top of the view | Another program wrote to the terminal | Press `Ctrl+L`. |
