---
name: install-cli
description: "Write the claude-security command to ~/.local/bin, to run a scan by name from your shell."
disable-model-invocation: true
---

Run `python3 "${CLAUDE_PLUGIN_ROOT}/scripts/cli.py" --install` as one Bash command. Show its output as printed. Do nothing else. If Claude Code does not allow the call, say so, and that nothing was installed.
